To get started, set your ANTHROPIC_API_KEY environment variable

Then run:
```
promptfoo eval
```

Afterwards, you can view the results by running `promptfoo view`
